Chapter 03

Step 2: Launch a pilot

Chapter 03
22 min remaining

Successful pilots deliver quick wins while building organizational capability. Choose projects carefully, showcase cross-functional potential, and learn rigorously from every experiment.

Choose initial projects carefully

We suggest selecting one or two initial projects that demonstrate AI's value while building organizational capability. These pilots should span different business functions to showcase AI's versatility. For example, building an internal chatbot might answer common IT and support questions, reduce help desk burden, or deploying a coding agent like Claude Code could accelerate software development while improving code quality across multiple business units.

When choosing your pilot project, ensure they abide by these two critical guidelines:

  • Evaluate potential pilots against clear ROI: Measure the potential business impact in specific terms like cost reduction or time savings, technical feasibility, user receptivity or process disruption, and resource requirements including both technology costs and implementation effort.
  • Prioritize projects where failure creates minimal business disruption: avoid selecting customer-facing applications or mission-critical processes for initial pilots regardless of their potential value.

Once you've aligned on your chosen pilot, structure pilot teams with clear roles and dedicated time commitments rather than treating AI as an additional responsibility for already-stretched resources. Assign a pilot lead who owns outcomes and coordinates across functions, technical resources who handle implementation and troubleshooting, business users who provide domain expertise and test real-world scenarios, and executive sponsors who remove organizational barriers and maintain stakeholder alignment.

Showcase cross-functional potential

Design pilots that reveal possibilities beyond their immediate scope. When legal teams see marketing's success with content generation, they begin imagining contract automation applications. When engineering demonstrates code review acceleration, finance envisions automated report generation. This cross-pollination of ideas drives organic expansion beyond initial implementation plans.

Create structured opportunities for cross-functional learning that accelerate insight transfer across the organization, such as a monthly "AI Showcase" where pilot teams highlight their projects. These sessions should include live demonstrations of AI capabilities, before-and-after comparisons of work processes, and open discussion about challenges encountered and solutions discovered.

Even well-designed pilots encounter obstacles. Anticipating common challenges and preparing response strategies prevents minor issues from derailing valuable initiatives. We outline several of the most prevalent, below.

  • User resistance and adoption gaps emerge when team members feel threatened by AI or find new workflows disruptive. Address this through early involvement in pilot design, hands-on training that builds confidence rather than just explaining features, and celebrating early adopters who become internal advocates. When a team member discovers a better way to use the technology, amplify their insight across the organization.
  • Data quality and availability issues often surface mid-pilot when teams discover their existing data isn't structured for AI applications. Rather than pausing the pilot, implement pragmatic workarounds such as starting with better-quality data subsets while simultaneously improving broader data practices, or using AI to help clean and structure the problematic data itself.
  • Integration complexity with legacy systems frequently exceeds initial estimates. Build in technical flexibility by starting with manual handoffs between AI and existing systems if necessary, then automating connections as you prove value. Perfect integration shouldn't block initial learning.
  • Scope creep threatens pilot timelines when teams discover additional applications mid-implementation. Maintain discipline by documenting new ideas in a "next phase" backlog rather than expanding current scope. This preserves pilot timeline integrity while ensuring good ideas aren't lost.

Conduct pilot post-mortems

Once each pilot concludes, the real work of learning begins, moving beyond surface metrics to understand the deeper story of what unfolded and why.

Start by examining the numbers but also evaluate quantitative metrics. In fact, these "anecdotal" proof points are often more informative, for instance, moments when users discovered unexpected benefits, the friction points that emerged in practice, the workarounds teams invented when the technology didn't quite fit their workflow.

On the technical side, probe system reliability, integration snags, data quality surprises, and infrastructure needs that only became apparent under real-world conditions. Understanding user adoption requires detective work—why did some teams embrace the technology while others quietly resisted? What practical barriers emerged?